# Summarization with Claude

Explore Claude's ability to summarize and synthesize information from multiple sources using various techniques.

## Contents

- `guide.ipynb`: Main tutorial notebook
- `data/`: Data files for examples and testing
- `evaluation/`: Evaluation scripts using Promptfoo

For evaluation instructions, see `evaluation/README.md`.
