
# Evaluations with Promptfoo

### A Note on This Evaluation Suite

1) Be sure to follow the instructions below - specifically the pre-requisites about required packages.

2) Running the full eval suite may require higher than normal rate limits. Consider only running a subset of tests in promptfoo.

3) Not every test will pass out of the box - we've designed the evaluation to be moderately challenging.

### Pre-requisities 
To use Promptfoo you will need to have node.js & npm installed on your system. For more information follow [this guide](https://docs.npmjs.com/downloading-and-installing-node-js-and-npm)  

You can install promptfoo using npm or run it directly using npx. In this guide we will use npx.  

*Note: For this example you will not need to run `npx promptfoo@latest init` there is already an initialized `promptfooconfig.yaml` file in this directory*  

See the official docs [here](https://www.promptfoo.dev/docs/getting-started)  

#### NOTE - Additional Deps
For this example you will need to install the following dependencies in order for our custom_evals to run properly.

`pip install nltk rouge-score`

### Getting Started

To get started, set your ANTHROPIC_API_KEY environment variable, or other required keys for the providers you selected. You can do `export ANTHROPIC_API_KEY=YOUR_API_KEY`.

Then, `cd` into the `evaluation` directory and write `npx promptfoo@latest eval -c promptfooconfig.yaml --output ../data/results.csv`

Afterwards, you can view the results by running `npx promptfoo@latest view`.

### How it Works

The promptfooconfig.yaml file is the heart of our evaluation setup. It defines several crucial sections:

Prompts:
- Prompts are imported from the prompts.py file.
- These prompts are designed to test various aspects of LM performance.


Providers:
- We configure different Claude versions and their settings here.
- This allows us to test across multiple models or with varying parameters (e.g., different `max_tokens` or effort settings).


Tests:
- Test cases are defined either in this file, or in this case imported from tests.yaml.
- These tests specify the inputs and expected outputs for our evaluations.
- Promptfoo offers various built-in test types (see docs), or you can define your own. We have 3 custom evaluations and 1 out of the box (contains method):
    - `bleu_eval.py`: Implements the BLEU (Bilingual Evaluation Understudy) score, which measures the similarity between machine-generated text and reference texts.
    - `rouge_eval.py`: Implements the ROUGE (Recall-Oriented Understudy for Gisting Evaluation) score, which assesses the quality of summarization by comparing it to reference summaries.
    - `llm_eval.py`: Contains custom evaluation metrics that leverage Language Models to assess various aspects of generated text, such as coherence, relevance, or factual accuracy.

Output:
- Specifies the format and location of evaluation results.
- Promptfoo supports various output formats too!

### Overriding the Python binary

By default, promptfoo will run python in your shell. Make sure python points to the appropriate executable.

If a python binary is not present, you will see a "python: command not found" error.

To override the Python binary, set the PROMPTFOO_PYTHON environment variable. You may set it to a path (such as /path/to/python3.11) or just an executable in your PATH (such as python3.11).